Claude Academy
Explore
All resources
Search
Loading
Explore
All resources
Browse
Lesson 3 of 4 · AI Fluency for pK-12 Train the Trainer
Deck and facilitator guide
Academy
/
Courses
/
AI Fluency for pK-12 Train the Trainer
AI Fluency for pK-12 Train the Trainer
Deck and facilitator guide
Lesson 3
30 min
Loading
Previous lesson
How to use the kit
Next lesson
Learner workbook
Lesson 3 of 4 · AI Fluency for pK-12 Train the Trainer
Deck and facilitator guide
Welcome
Introduction: From learner to trainer
pK-12 Train the Trainer Kit
How to use the kit
Deck and facilitator guide
Learner workbook
Course complete