Loading

Your Train the Trainer kit

Estimated time: ~10 minutes to review

Everything you need to run an AI Fluency session for pK-12 educators, in one place. The kit has three ready-to-use pieces:

  • The deck: the full workshop, slide by slide, ready to project.
  • The facilitator guide: the key points and activity setup for every slide, so you can run the session with confidence.
  • The learner workbook: a hands-on companion to hand to your teachers so they can practice the 4Ds themselves.

How to use the deck and facilitator guide

The deck and facilitator guide live together in the next lesson, Deck and facilitator guide. Open it to:

  • Present. Click through the deck with the Back and Next buttons, your arrow keys, or the “Jump to section” menu. You can personalize the “Meet your facilitator” slide, and it saves in your browser.
  • Turn on speaker notes. Toggle the notes on to see the facilitator guide, the key points and activity setup for each slide, right below the slide as you present.
  • Download. Use the Download menu to save the deck and the facilitator guide as a PDF or an HTML file, so you can present offline or print handouts.

How to use the learner workbook

The workbook is in the last lesson, give it to the participants to follow along. They review key points, work through the exercises as they go, and can download or print their responses to keep after the session.

Acknowledgments and license

Copyright 2026 Anthropic and the American Federation of Teachers. Based on the AI Fluency Framework developed by Prof. Rick Dakan (Ringling College of Art and Design) and Prof. Joseph Feller (University College Cork). Released under the CC BY-NC-SA 4.0 license.