Loading
In this lessonBy the end, you’ll be able to
  • See how this Train the Trainer kit connects to AI Fluency for pK-12 Educators
  • Understand why educator voice belongs at the center of AI decisions
  • Know what's in the kit and how to use it to run your own session

What you'll learn

Estimated time: ~5 minutes

This short lesson sets you up to facilitate. By the end you'll be able to:

  • See how this Train the Trainer kit connects to AI Fluency for pK-12 Educators
  • Understand why educator voice belongs at the center of AI decisions
  • Know what's in the kit and how to use it to run your own session

From learner to trainer

If you've completed AI Fluency for pK-12 Educators, you already have the foundation: the 4D Framework, the guardrails, and the judgment to use AI well in your own practice. This course turns that foundation outward, giving you a ready-to-run deck, a facilitator guide, and grade-band exercises to walk a room of your colleagues through the same journey, in your voice.

AI is reshaping education right now, and the decisions being made today will shape classrooms for years. Educators have to be in the room when those decisions get made: you're closest to the impact, and no algorithm can replicate the relational, human work at the heart of teaching. That's the why behind everything you'll facilitate in this kit.

Haven't taken the main course yet? Start there first; this kit assumes you've already built your own fluency.

What's next

The next lesson, Train the trainer kit, lays out everything included and how to use it: a ready-to-run workshop deck, a facilitator guide with slide-by-slide talking points and timing (built into the deck as speaker notes you can toggle on), and a learner workbook to hand to your teachers.

Acknowledgments and license

Copyright 2026 Anthropic and the American Federation of Teachers. Based on the AI Fluency Framework developed by Prof. Rick Dakan (Ringling College of Art and Design) and Prof. Joseph Feller (University College Cork). Released under the CC BY-NC-SA 4.0 license.