Loading

The learner workbook

An asset to pass to your learners. Unlike the deck and facilitator guide, which are for you, this workbook is for the people you train. It turns the workshop into something they do: a warm-up reflection, the core 4D activities, a delegation matrix, and a commitment to close.

How to use it. Try the workbook below yourself first. Then use the buttons at the bottom to download it as an HTML file (a fillable copy you can email or post) or a PDF (a printable version). Each learner's responses stay on their own device.

Loading

What's next

That's the full Train the Trainer kit: the deck, the facilitator guide, and the learner workbook. Take them back to your building, adapt them to your room, and lead your colleagues through the 4D Framework, delivered in your voice. Revisit AI Fluency for pK-12 Educators any time to keep deepening your own practice.

Acknowledgments and license

Copyright 2026 Anthropic and the American Federation of Teachers. Based on the AI Fluency Framework developed by Prof. Rick Dakan (Ringling College of Art and Design) and Prof. Joseph Feller (University College Cork). Released under the CC BY-NC-SA 4.0 license.